# Skills Cookbook - Claude Code Guide

## Project Overview

This is a comprehensive Jupyter notebook cookbook demonstrating Claude's Skills feature for document generation (Excel, PowerPoint, PDF). It's designed for developers learning to integrate Skills into their applications.

## Quick Start Commands

### Environment Setup
```bash
# Create and activate virtual environment
python -m venv venv
source venv/bin/activate  # On Windows: venv\Scripts\activate

# Install dependencies (MUST use local whl for Skills support)
pip install -r requirements.txt

# Configure API key
cp .env.example .env
# Edit .env and add your ANTHROPIC_API_KEY
```

### Running Notebooks
```bash
# Launch Jupyter
jupyter notebook

# Or use VSCode with Jupyter extension
# Make sure to select the venv kernel in VSCode: Cmd+Shift+P → "Python: Select Interpreter"
```

### Testing & Verification
```bash
# Verify environment and SDK version
python -c "import anthropic; print(f'SDK Version: {anthropic.__version__}')"

# Check outputs directory for generated files
ls -lh outputs/
```

## Architecture Overview

### Directory Structure
```
skills/
├── notebooks/              # 3 progressive Jupyter notebooks
│   ├── 01_skills_introduction.ipynb
│   ├── 02_skills_financial_applications.ipynb  # WIP
│   └── 03_skills_custom_development.ipynb      # WIP
├── sample_data/           # Financial datasets for examples
├── custom_skills/         # Custom skill development area
├── outputs/               # Generated files (xlsx, pptx, pdf)
├── file_utils.py          # Files API helper functions
└── docs/                  # Implementation tracking
```

### Key Technical Details

**Beta API Requirements:**
- All Skills functionality uses `client.beta.*` namespace
- Required beta headers: `code-execution-2025-08-25`, `files-api-2025-04-14`, `skills-2025-10-02`
- Must use `client.beta.messages.create()` with `container` parameter
- Code execution tool (`code_execution_20250825`) is REQUIRED
- Use pre-built Agent skills by referencing their `skill_id` or create and upload your own via the Skills API

**Files API Integration:**
- Skills generate files and return `file_id` attributes
- Use `client.files.download()` to download files (GA in SDK 2.x; `client.beta.files` still works)
- Use `client.files.retrieve_metadata()` to get file info
- Helper functions in `file_utils.py` handle extraction and download

**Built-in Skills:**
- `xlsx` - Excel workbooks with formulas and charts
- `pptx` - PowerPoint presentations
- `pdf` - PDF documents
- `docx` - Word documents

## Development Gotchas

### 1. SDK Version
**Important**: Ensure you have the Anthropic SDK version 2.0.0 or later. In 2.x the Skills and Files APIs are GA (`client.skills`, `client.files`); skill objects expose `display_name` / `latest_version_id` and skill versions are addressed by `id`.
```bash
pip install "anthropic>=2.0.0"
# Restart Jupyter kernel after installation if upgrading!
```

### 2. Beta Namespace for Skills Messages
**Problem**: `betas` parameter not recognized
**Solution**: Use `client.beta.messages.create()` for requests that pass `betas=[...]`; download files with `client.files.download()`
```python
# ❌ Wrong
response = client.messages.create(container={...}, betas=[...])
content = client.files.content(file_id)

# ✅ Correct
response = client.beta.messages.create(container={...}, betas=[...])
content = client.files.download(file_id)
```

### 3. Beta Headers Placement
**Problem**: Setting Skills beta in default_headers requires code_execution on ALL requests
**Solution**: Use `betas` parameter per-request instead
```python
# ❌ Wrong (affects all requests)
client = Anthropic(default_headers={"anthropic-beta": "skills-2025-10-02"})

# ✅ Correct (per-request)
response = client.beta.messages.create(
    betas=["code-execution-2025-08-25", "files-api-2025-04-14", "skills-2025-10-02"],
    ...
)
```

### 4. File ID Extraction
**Problem**: Response structure differs from standard Messages API
**Solution**: File IDs in `bash_code_execution_tool_result.content.content[0].file_id`
```python
# Use file_utils.extract_file_ids() - handles beta response structure
from file_utils import extract_file_ids, download_all_files
file_ids = extract_file_ids(response)
```

### 5. Files API Response Objects
**Problem**: `'BinaryAPIResponse' object has no attribute 'content'`, `'FileMetadata' object has no attribute 'size'`
**Solution**: Use `.read()` for file content and `.size_bytes` for file size
```python
# ❌ Wrong
file_content = client.files.download(file_id)
with open(path, 'wb') as f:
    f.write(file_content.content)  # No .content attribute!

# ✅ Correct
file_content = client.files.download(file_id)
with open(path, 'wb') as f:
    f.write(file_content.read())  # Use .read()

# FileMetadata fields: id, filename, size_bytes (not size), mime_type, created_at, type, downloadable, expires_at
metadata = client.files.retrieve_metadata(file_id)
print(f"Size: {metadata.size_bytes} bytes")  # Use size_bytes, not size
```

### 6. Jupyter Kernel Selection
**Problem**: Wrong Python interpreter = wrong dependencies
**Solution**: Always select venv kernel in VSCode/Jupyter
- VSCode: Cmd+Shift+P → "Python: Select Interpreter" → select venv
- Jupyter: Kernel → Change Kernel → select venv

### 7. Module Reload Required
**Problem**: Changes to `file_utils.py` not reflected in running notebooks
**Solution**: Restart kernel or reload module
```python
import importlib
importlib.reload(file_utils)
```

### 8. Document Generation Times
**Problem**: File creation takes longer than typical API calls, users may think cell is frozen
**Actual Observed Times:**
- Excel: ~2 minutes
- PowerPoint: ~1-2 minutes (simple 2-3 slide presentations)
- PDF: ~1-2 minutes

**Solution**: Add clear timing expectations before file creation cells
```markdown
**⏱️ Note**: Excel generation typically takes 1-2 minutes.
Be patient - the cell will show [*] while running!
```
**Important**: Keep examples simple and focused. Generation times are consistent at 1-2 minutes for well-scoped examples.

## Common Tasks

### Adding a New Notebook Section
1. Follow existing structure in `01_skills_introduction.ipynb`
2. Include setup cell with imports and beta headers
3. Show API call, response handling, file download
4. Add error handling examples
5. Update `docs/skills_cookbook_plan.md` checklist

### Creating Sample Data
1. Add realistic financial data to `sample_data/`
2. Use CSV for tabular, JSON for structured
3. Include headers and proper formatting
4. Reference in notebook with pandas
5. Keep file sizes reasonable (<100KB)

### Testing File Download
1. Run notebook cell to generate file
2. Check response for file_id
3. Use `download_all_files()` helper
4. Verify file in `outputs/` directory
5. Open file in native app to validate

**Note**: Files are overwritten by default. You'll see `[overwritten]` in the download summary when a file already existed. Set `overwrite=False` to prevent this.

### Debugging API Errors
1. Check SDK version: `anthropic.__version__` should be `2.0.0` or later
2. Verify beta headers are passed per-request
3. Ensure code_execution tool is included
4. Check response structure with `print(response)`
5. Look for error details in `response.stop_reason`

## Testing Checklist

Before committing notebook changes:
- [ ] Restart kernel and run all cells
- [ ] Verify all file downloads work
- [ ] Check outputs/ for generated files
- [ ] Validate files open correctly in native apps
- [ ] Update skills_cookbook_plan.md checklist
- [ ] Test in fresh virtual environment

## Resources

- **API Reference**: https://docs.claude.com/en/api/messages
- **Files API**: https://docs.claude.com/en/api/files-content
- **Skills Documentation**: https://docs.claude.com/en/docs/agents-and-tools/agent-skills/overview

## Project-Specific Notes

- **Focus Domain**: Finance & Analytics with practical business applications
- **Target Audience**: Intermediate developers and business analysts
- **Notebook 1**: Complete and tested (file downloads working)
- **Notebook 2**: Financial Applications - next priority
- **Notebook 3**: Custom Skills Development - after Notebook 2

## Environment Variables

Required in `.env`:
```bash
ANTHROPIC_API_KEY=your-api-key-here
```

Optional (for advanced examples):
```bash
ANTHROPIC_BASE_URL=https://api.anthropic.com  # If using proxy
```
