# Claude Skills Cookbook 🚀

A comprehensive guide to using Claude's Skills feature for document generation, data analysis, and business automation. This cookbook demonstrates how to leverage Claude's built-in skills for Excel, PowerPoint, and PDF creation, as well as how to build custom skills for specialized workflows.

> **🎯 See Skills in Action:** Check out **[Claude Creates Files](https://www.anthropic.com/news/create-files)** to see how these Skills power Claude's ability to create and edit documents directly in Claude.ai and the desktop app!

## What are Skills?

Skills are organized packages of instructions, executable code, and resources that give Claude specialized capabilities for specific tasks. Think of them as "expertise packages" that Claude can discover and load dynamically to:

- Create professional documents (Excel, PowerPoint, PDF, Word)
- Perform complex data analysis and visualization
- Apply company-specific workflows and branding
- Automate business processes with domain expertise

📖 Read our engineering blog post on [Equipping agents for the real world with Skills](https://www.anthropic.com/engineering/equipping-agents-for-the-real-world-with-agent-skills)

## Key Features

- ✨ **Progressive Disclosure Architecture** - Skills load only when needed, optimizing token usage
- 📊 **Financial Focus** - Real-world examples for finance and business analytics
- 🔧 **Custom Skills Development** - Learn to build and deploy your own skills
- 🎯 **Production-Ready Examples** - Code you can adapt for immediate use

## Cookbook Structure

### 📚 [Notebook 1: Introduction to Skills](notebooks/01_skills_introduction.ipynb)

Learn the fundamentals of Claude's Skills feature with quick-start examples.

- Understanding Skills architecture
- Setting up the API with beta headers
- Creating your first Excel spreadsheet
- Generating PowerPoint presentations
- Exporting to PDF format

### 💼 [Notebook 2: Financial Applications](notebooks/02_skills_financial_applications.ipynb)

Explore powerful business use cases with real financial data.

- Building financial dashboards with charts and pivot tables
- Portfolio analysis and investment reporting
- Cross-format workflows: CSV → Excel → PowerPoint → PDF
- Token optimization strategies

### 🔧 [Notebook 3: Custom Skills Development](notebooks/03_skills_custom_development.ipynb)

Master the art of creating your own specialized skills.

- Building a financial ratio calculator
- Creating company brand guidelines skill
- Advanced: Financial modeling suite
- [Best practices](https://docs.claude.com/en/docs/agents-and-tools/agent-skills/best-practices) and security considerations

## Quick Start

### Prerequisites

- Python 3.8 or higher
- Anthropic API key ([get one here](https://console.anthropic.com/))
- Jupyter Notebook or JupyterLab

### Installation

1. **Clone the repository**

```bash
git clone https://github.com/anthropics/claude-cookbooks.git
cd claude-cookbooks/skills
```

2. **Create virtual environment** (recommended)

```bash
python -m venv venv
source venv/bin/activate  # On Windows: venv\Scripts\activate
```

3. **Install dependencies**

```bash
pip install -r requirements.txt
```

4. **Configure API key**

```bash
cp .env.example .env
# Edit .env and add your ANTHROPIC_API_KEY
```

5. **Launch Jupyter**

```bash
jupyter notebook
```

6. **Start with Notebook 1**
   Open `notebooks/01_skills_introduction.ipynb` and follow along!

## Sample Data

The cookbook includes realistic financial datasets in `sample_data/`:

- 📊 **financial_statements.csv** - Quarterly P&L, balance sheet, and cash flow data
- 💰 **portfolio_holdings.json** - Investment portfolio with performance metrics
- 📋 **budget_template.csv** - Department budget with variance analysis
- 📈 **quarterly_metrics.json** - KPIs and operational metrics

## Project Structure

```
skills/
├── notebooks/                    # Jupyter notebooks
│   ├── 01_skills_introduction.ipynb
│   ├── 02_skills_financial_applications.ipynb
│   └── 03_skills_custom_development.ipynb
├── sample_data/                  # Financial datasets
│   ├── financial_statements.csv
│   ├── portfolio_holdings.json
│   ├── budget_template.csv
│   └── quarterly_metrics.json
├── custom_skills/                # Your custom skills
│   ├── financial_analyzer/
│   ├── brand_guidelines/
│   └── report_generator/
├── outputs/                      # Generated files
├── docs/                         # Documentation
├── requirements.txt             # Python dependencies
├── .env.example                 # Environment template
└── README.md                    # This file
```

## API Configuration

Skills require specific beta headers. The notebooks handle this automatically, but here's what's happening behind the scenes:

```python
from anthropic import Anthropic

client = Anthropic(
    api_key="your-api-key",
    default_headers={
        "anthropic-beta": "code-execution-2025-08-25,files-api-2025-04-14,skills-2025-10-02"
    }
)
```

**Required Beta Headers:**

- `code-execution-2025-08-25` - Enables code execution for Skills
- `files-api-2025-04-14` - Required for downloading generated files
- `skills-2025-10-02` - Enables Skills feature

## Working with Generated Files

When Skills create documents (Excel, PowerPoint, PDF, etc.), they return `file_id` attributes in the response. You must use the **Files API** to download these files.

### How It Works

1. **Skills create files** during code execution
2. **Response includes file_ids** for each created file
3. **Use Files API** to download the actual file content
4. **Save locally** or process as needed

### Example: Creating and Downloading an Excel File

```python
from anthropic import Anthropic

client = Anthropic(api_key="your-api-key")

# Step 1: Use a skill to create a file
response = client.messages.create(
    model="claude-sonnet-5-5",
    max_tokens=4096,
    container={
        "skills": [
            {"type": "anthropic", "skill_id": "xlsx", "version": "latest"}
        ]
    },
    tools=[{"type": "code_execution_20250825", "name": "code_execution"}],
    messages=[{
        "role": "user",
        "content": "Create an Excel file with a simple budget spreadsheet"
    }]
)

# Step 2: Extract file_id from the response
file_id = None
for block in response.content:
    if block.type == "tool_result" and hasattr(block, 'output'):
        # Look for file_id in the tool output
        if 'file_id' in str(block.output):
            file_id = extract_file_id(block.output)  # Parse the file_id
            break

# Step 3: Download the file using Files API
if file_id:
    file_content = client.files.download(file_id=file_id)

    # Step 4: Save to disk
    with open("outputs/budget.xlsx", "wb") as f:
        f.write(file_content.read())

    print(f"✅ File downloaded: budget.xlsx")
```

### Files API Methods

The Files API is GA in the Anthropic SDK 2.x, so these calls live on `client.files` (the older `client.beta.files` namespace still works).

```python
# Download file content (binary)
content = client.files.download(file_id="file_abc123...")
with open("output.xlsx", "wb") as f:
    f.write(content.read())  # Use .read() not .content

# Get file metadata
info = client.files.retrieve_metadata(file_id="file_abc123...")
print(f"Filename: {info.filename}, Size: {info.size_bytes} bytes")  # Use size_bytes not size

# List all files
files = client.files.list()
for file in files.data:
    print(f"{file.filename} - {file.created_at}")

# Delete a file
client.files.delete(file_id="file_abc123...")
```

**Important Notes:**

- Files are stored temporarily on Anthropic's servers
- Downloaded files should be saved to your local `outputs/` directory
- The Files API uses the same API key as the Messages API
- All notebooks include helper functions for file download
- **Files are overwritten by default** - rerunning cells will replace existing files (you'll see `[overwritten]` in the output)

See the [Files API documentation](https://docs.claude.com/en/api/files-content) for complete details.

## Built-in Skills Reference

Claude comes with these pre-built skills:

| Skill      | ID     | Description                                                                 |
| ---------- | ------ | --------------------------------------------------------------------------- |
| Excel      | `xlsx` | Create and manipulate Excel workbooks with formulas, charts, and formatting |
| PowerPoint | `pptx` | Generate professional presentations with slides, charts, and transitions    |
| PDF        | `pdf`  | Create formatted PDF documents with text, tables, and images                |
| Word       | `docx` | Generate Word documents with rich formatting and structure                  |

## Creating Custom Skills

Custom skills follow this structure:

```
my_skill/
├── SKILL.md           # Required: Instructions for Claude
├── scripts/           # Optional: Python/JS code
│   └── processor.py
└── resources/         # Optional: Templates, data
    └── template.xlsx
```

Learn more in [Notebook 3](notebooks/03_skills_custom_development.ipynb).

## Common Use Cases

### Financial Reporting

- Automated quarterly reports
- Budget variance analysis
- Investment performance dashboards

### Data Analysis

- Excel-based analytics with complex formulas
- Pivot table generation
- Statistical analysis and visualization

### Document Automation

- Branded presentation generation
- Report compilation from multiple sources
- Cross-format document conversion

## Performance Tips

1. **Use Progressive Disclosure**: Skills load in stages to minimize token usage
2. **Batch Operations**: Process multiple files in a single conversation
3. **Skill Composition**: Combine multiple skills for complex workflows
4. **Cache Reuse**: Use container IDs to reuse loaded skills

## Troubleshooting

### Common Issues

**API Key Not Found**

```
ValueError: ANTHROPIC_API_KEY not found
```

→ Make sure you've copied `.env.example` to `.env` and added your key

**Skills Beta Header Missing**

```
Error: Skills feature requires beta header
```

→ Ensure you're using the correct beta headers as shown in the notebooks

**Token Limit Exceeded**

```
Error: Request exceeds token limit
```

→ Break large operations into smaller chunks or use progressive disclosure

## Resources

### Documentation

- 📖 [Claude API Documentation](https://docs.anthropic.com/en/api/messages)
- 🔧 [Skills Documentation](https://docs.claude.com/en/docs/agents-and-tools/agent-skills/overview)

### Support Articles

- 📚 [Teach Claude your way of working using Skills](https://support.claude.com/en/articles/12580051-teach-claude-your-way-of-working-using-skills) - User guide for working with Skills
- 🛠️ [How to create a skill with Claude through conversation](https://support.claude.com/en/articles/12599426-how-to-create-a-skill-with-claude-through-conversation) - Interactive skill creation guide

### Community & Support

- 💬 [Claude Support](https://support.claude.com)
- 🐙 [GitHub Issues](https://github.com/anthropics/claude-cookbooks/issues)

## Contributing

We welcome contributions! Please see [CONTRIBUTING.md](../CONTRIBUTING.md) for guidelines.

## License

This cookbook is provided under the MIT License. See [LICENSE](../LICENSE) for details.

## Acknowledgments

Special thanks to the Anthropic team for developing the Skills feature and providing the SDK.

---

**Questions?** Check the [FAQ](docs/FAQ.md) or open an issue.

**Ready to start?** Open [Notebook 1](notebooks/01_skills_introduction.ipynb) and let's build something amazing! 🎉
